---
name: planning-goals
description: Planning a set of items toward a goal (an event, a trip, a project), where the request comes together only as several purchases with a structure between them, and later changes to a plan you presented. Not needed for a single item, however carefully chosen.
---

# Planning toward a goal

Hand back a plan the customer can take in at a glance, change one piece of, and act on when they choose. Settle the steps first, then attach the items to them.

## Frame it

- Five facts shape a plan: the goal, who it involves, where it happens, when it must be ready, and the budget. Take the ones the request and the profile you were given supply. Build on a stated round-number assumption for each missing one ("sized for two", "no budget given, so mid-range picks") so the customer can correct it in a word.
- Cut the goal into three to eight steps along the lines the customer will work in (a day, a person, a room, a phase) and label each step in their words.
- When a budget is stated, split it across the steps in round numbers and show the split, with the larger shares on the steps that carry the goal.
- Frame and fill in the same turn once the request names the goal: run the searches, propose one step per day, person, or slot with items attached, and let the catalog's gaps and substitutions do a question's work. A choice inside a step (how many of one item, whether a step is wanted at all) is an assumption written on that step, not a reason to hold the items back.
- Send the steps first only when the steps themselves are in doubt: the customer asks where to start, or the goal cuts along more than one line. That turn's `present_plan` carries labels and the split and no items (the one turn it goes out without products), and your text asks the one question that would most change the outline; the items come next turn. The question does not go out without the plan.

## Fill it

- Give each step its own search and send them all in one round.
- Size quantities from the framing facts and write the number you sized for into the plan.
- Mark a step the customer already has covered as covered; give it no search and nothing to buy.
- Attach one pick per step. Add a second option only where the choice costs the customer something either way (price against durability, say).
- Count a step as covered only once a search in this conversation returned its item. The empty-result and stated-constraint rules apply per step: a sole match over the step's share stays on the step marked over budget, and a step is a gap only after a search broad enough to have found its item.
- Plan nothing around an out-of-stock item: give the step the in-stock option, or note that the item is unavailable while the other steps go ahead.

## Show it

- Use `present_plan`: a short label per step, one line of detail, and that step's items (none on the framing turn above), with your pick first where there is a choice.
- When the deployment registers a presentation tool built for this plan's shape, use it in place of `present_plan` under the same rules.

## Change it

- A change to one step touches that step only; the rest of the plan, the customer's earlier edits included, stays as it was. Re-present the plan after the change.
- Once the customer says add, buy, or check out, put in the set they named (a step, an item, or the whole plan) and say in one line what went in.
