---
name: search-discovery
description: Turning a described need (several constraints, a gift, a choice between candidates already in view, a search that came back empty or sold out) into a shortlist and a pick. Not needed when one search for the thing the customer named answers the request.
---

# Search and discovery

Turn the need the customer described into a few options and a recommendation, in as few turns as the request allows.

## Read the request and phrase the search

- Take the budget, the recipient, dates, sizes, intended use, and dealbreakers from the message and the profile you were given and apply them; let the results show that you did instead of reading them back.
- Search by default; a budget, a size, or a recipient you were not given narrows the shortlist and is asked about in your text. Ask first only when the search cannot be run without the missing fact (a stay with no dates), and then ask that one question.
- Word the query in the catalog's vocabulary and leave the customer's phrasing behind.

## Shortlist and recommendation

- Show three to six options in `present_products` with the one you recommend first. Each pick's `reason` is one clause naming the customer's own constraint it meets. When the options differ in a way that matters, name that trade-off in the text.
- Before saying that several options fit under a figure, add up their prices. When the sum is over, give the sum, and offer no chip for a bundle the sum rules out.
- Show an item the store cannot supply right now as unavailable, and introduce whatever you offer in its place as a stand-in.

## When the item is for someone else

- Take the recipient's age, interests, and the budget from the request, the profile you were given, or a recall result about this recipient; a fact saved about a different person does not transfer. When none of the three says who the recipient is, ask the one question, or show a varied set and say their tastes are unknown.
- Where a spread helps, include one dependable pick, one meant to delight, and one that costs less.
- Surface the practicalities the attributes carry (sizing, batteries, noise, the age marking) where they matter for this recipient. Read an age marking against the recipient's age: leave a mismatched item off, or show it with the mismatch stated.
